# Reduced MCP session initialization overhead

**Type:** Improvement
**Status:** Draft - needs comms review

## Summary

We've reduced the number of initialization handshakes when connecting to MCP servers.

## Details

Claude.ai now performs fewer round-trips during MCP session setup, resulting in faster connection times for MCP servers.

## Action Required

No action required. This is a performance improvement.

## Resources

- [MCP Connector Documentation](https://platform.claude.com/docs/en/agents-and-tools/mcp-connector)
